# Knowledge Graph Construction with Claude

Learn how to build knowledge graphs from unstructured text using Claude for the classical KG construction tasks: named entity recognition, relation extraction, entity resolution, and entity summarization.

## Contents

- `guide.ipynb`: Main tutorial notebook
- `data/`: Gold-standard triples for evaluation
- `evaluation/`: Precision/recall scoring scripts

For evaluation instructions, see `evaluation/README.md`.
