# Knowledge Graph Extraction Evaluation

Scores entity and relation extraction against the hand-labeled gold set in `../data/sample_triples.json`.

## Running

From the repository root, install dependencies and set your API key:

```bash
uv sync --all-extras
cp .env.example .env  # then edit .env to add ANTHROPIC_API_KEY
```

Then:

```bash
uv run python capabilities/knowledge_graph/evaluation/eval_extraction.py
```

## Metrics

**Entity P/R/F1** — an extracted entity counts as a true positive if its canonicalized name matches a gold entity in the same document. Canonicalization lowercases and maps known surface-form variants ("National Aeronautics and Space Administration" → "nasa") via `data/alias_map.json`.

**Relation P/R/F1** — a relation counts as a true positive if both canonicalized endpoints match a gold (source, target) pair. **Predicate wording is ignored**: "commanded" and "was commander of" both count, but so would a semantically wrong predicate like "destroyed" between the same two entities. This makes the reported relation recall an upper bound — it measures whether the extractor found the right *connections*, not whether it labeled them correctly. For stricter scoring you would add a predicate-similarity check (e.g. a Claude judge call per candidate pair).

## Expected baseline

The ranges below were recorded with `claude-haiku-4-5` and the extraction prompt from the guide; the script now defaults to `claude-haiku-5-5`, so re-run it to refresh them:

| Metric | P | R | F1 |
|---|---|---|---|
| Entities | 0.80–0.90 | 0.70–0.85 | 0.75–0.85 |
| Relations | 0.70–0.85 | 0.55–0.70 | 0.60–0.75 |

These ranges are indicative; actual scores vary run-to-run due to model non-determinism.

Recall on relations is the hard number — the extractor tends to be conservative, preferring fewer high-confidence edges over exhaustive coverage. Tuning the extraction prompt for higher recall (e.g. "extract every stated relationship, even minor ones") trades precision for recall.
